---
title: Security posture in the Compliance API
url: https://platform.claude.com/docs/en/manage-claude/compliance-security-posture/overview
description: Understand what the Compliance API exposes about the Security posture page (Security Center) in claude.ai and where to start.
---

<Note>
  To enable the Compliance API, see [Set up the Compliance API](https://platform.claude.com/docs/en/manage-claude/compliance-api-access).
</Note>

The **Security posture** page in claude.ai **Organization settings** compares your organization’s Claude settings with Anthropic’s recommended security controls. Through the Compliance API, your security tools can read the changes that the page records. They can also read current results. Security posture reports on your settings and does not change them. The sidebar item is **Security posture**, and the page it opens is headed **Security Center**.

## Choose your path

To get changes on the page into your security information and event management (SIEM) system, start with [Send Security posture events to your SIEM](https://platform.claude.com/docs/en/manage-claude/compliance-security-posture/send-events). If you already ingest the whole Activity Feed, you have them; check two things in the [If you already ingest the full feed](https://platform.claude.com/docs/en/manage-claude/compliance-security-posture/send-events#if-you-already-ingest-the-full-feed) section.

* To alert on risky changes, see [Detect changes in Security posture](https://platform.claude.com/docs/en/manage-claude/compliance-security-posture/detect-changes).
* To normalize to the Open Cybersecurity Schema Framework (OCSF), see [Map Security posture events to OCSF](https://platform.claude.com/docs/en/manage-claude/compliance-security-posture/ocsf-mapping).
* To find who accepted which risk, when, and until when, see [Security posture events reference](https://platform.claude.com/docs/en/manage-claude/compliance-security-posture/events-reference); for risks in effect, see [Current results](https://platform.claude.com/docs/en/manage-claude/compliance-security-posture/overview#current-results).

To work with current results from the endpoint, use these pages:

* For dashboards, see [Security posture results reference](https://platform.claude.com/docs/en/manage-claude/compliance-security-posture/results-reference).
* To verify stored events, see [Check stored Security posture events against current results](https://platform.claude.com/docs/en/manage-claude/compliance-security-posture/check-events-against-results).
* If the endpoint and the page disagree, see [How an attestation shows in the response](https://platform.claude.com/docs/en/manage-claude/compliance-security-posture/results-reference#how-an-attestation-shows-in-the-response).

For help with the Security posture page itself, use these pages:

* To learn who can see the Security posture page, attest on it, or turn it off and on, see [Roles for the Security posture page](https://platform.claude.com/docs/en/manage-claude/compliance-security-posture/roles).
* If the Security posture page refuses to save an attestation because of its comment, see [Refused saves on the Security posture page](https://platform.claude.com/docs/en/manage-claude/compliance-security-posture/refused-saves).
* To learn how long Anthropic stores attestations and how they are encrypted, see [Attestation retention and encryption](https://platform.claude.com/docs/en/manage-claude/compliance-security-posture/attestation-retention).

To understand the data, read on.

## What Security posture evaluates

Security posture evaluates a list of controls and gives each one a result.

### Controls

A control is one recommended setting or practice, such as single sign-on. Each control has a display name and an identifier. The identifier is the same for every organization. A control can also have a current value (`current_value`) and a recommended value (`desired_state`). Controls come in three kinds:

| Kind | What decides its result | Example |
| ----- | ----- | ----- |
| Automatic control | An automatic check of the current value against the recommended value, unless an attestation is in effect. | `sso_enabled` |
| Manual control | A person, because Anthropic cannot read the setting, for example when it lives in another vendor’s console. | `oauth_conditional_access` |
| Information-only control | Nothing: there is no recommended value, so the control is reported and not rated. | `allowed_invite_domains` |

### Attestations

An attestation is a person’s recorded statement of how the organization stands on a control; it is not the result of a check. Most controls can carry an attestation, automatic ones included, whatever their check’s result. An attestation has one of three values:

* Completed (`completed`): the control is in place.
* Accepted risk (`accepted_risk`): the control is not in place, and the organization accepts the risk.
* Failed (`control_failed`): the control is not in place.

Someone who can attest does so on the page. The API reads attestations and cannot make them. The page can ask a question when someone attests and sometimes requires an answer. It stores the answer with the attestation as its comment, up to 2,000 characters (see [Attestation retention and encryption](https://platform.claude.com/docs/en/manage-claude/compliance-security-posture/attestation-retention)). An Activity Feed activity never includes the comment or shows that one exists. The endpoint returns no comments either.

To learn who can attest, see [Roles for the Security posture page](https://platform.claude.com/docs/en/manage-claude/compliance-security-posture/roles).

When someone saves an attestation, Security posture gives the attestation an end date that falls 90 days after the save. If that person chooses to save the attestation without an end date, the attestation gets none.

### Results

Each control has one of four results.

| Result | Meaning |
| ----- | ----- |
| Passed (`passed`) | Meets the recommended value, or an attestation of Completed or Accepted risk is in effect. |
| Failed (`failed`) | Does not meet the recommended value or is attested as Failed (`control_failed`). |
| Not attested (`not_attested`) | A manual control with no attestation in effect. |
| Descriptive (`descriptive`) | Not rated, even when attested; it covers information-only controls and controls that do not apply or could not be read. |

An accepted risk in effect counts as Passed on an automatic or manual control, though the control is not in place. In the response, an automatic control [attested as Completed while its check fails](https://platform.claude.com/docs/en/manage-claude/compliance-security-posture/results-reference#how-an-attestation-shows-in-the-response) is `failed`.

### What ends an attestation

An attestation stays in effect until one of three things happens:

* Someone clears or changes it.
* Its end date (`review_date`) arrives.
* On an automatic or information-only control, the current value changes, or, for an accepted risk on some automatic controls, the check passes.

Without an attestation in effect, an automatic control’s result follows its check, and a manual control is Not attested.

## Changes over time: the Activity Feed

The Activity Feed answers what changed, when, and who changed it. It records an activity when someone attests to a control, changes an attestation, or clears one, and sometimes when one ends automatically.

These pages’ titles call the activities events. Reading them takes the `read:compliance_activities` or `read:org_audit` scope. [Security posture events reference](https://platform.claude.com/docs/en/manage-claude/compliance-security-posture/events-reference) lists their fields. To collect them, see [Send Security posture events to your SIEM](https://platform.claude.com/docs/en/manage-claude/compliance-security-posture/send-events).

## Current results: the endpoint

The endpoint answers what a control’s result is at the time of the request. Use it to report across the organizations under your [parent organization](https://platform.claude.com/docs/en/manage-claude/compliance-api#how-the-compliance-api-works). Each call reads one organization and returns no history. For each control it lists, the response gives its `id`, `display_name`, and result in `rating`, using the identifiers in the [results table](https://platform.claude.com/docs/en/manage-claude/compliance-security-posture/overview#results).

Calling it takes the `read:compliance_org_data` or `read:org_audit` scope.

The page, the endpoint, and the feed do not always show the same thing, because the response leaves out some controls and some attestations. See [How an attestation shows in the response](https://platform.claude.com/docs/en/manage-claude/compliance-security-posture/results-reference#how-an-attestation-shows-in-the-response) and [Check stored Security posture events against current results](https://platform.claude.com/docs/en/manage-claude/compliance-security-posture/check-events-against-results).

## Availability

**If your organization is on Claude Enterprise, Security posture is available to it, and its parent organization has the Compliance API enabled,** the Activity Feed records attestation activities for it, and the endpoint returns your organization’s results.

You also need a Compliance Access Key with the matching scope. These pages assume you have read [Set up the Compliance API](https://platform.claude.com/docs/en/manage-claude/compliance-api-access) and [Query the Activity Feed](https://platform.claude.com/docs/en/manage-claude/compliance-activity-feed).

**If your organization is on another plan or is a Claude Console organization,** the Activity Feed records no Security posture activities for it, and the endpoint returns 404.

**If the Security posture page has been turned off for your organization,** the endpoint returns 404 for your organization until the page is turned on. Even a key for the parent organization gets that 404.

To learn who can turn the Security posture page on, see [Roles for the Security posture page](https://platform.claude.com/docs/en/manage-claude/compliance-security-posture/roles).

For some organizations, the endpoint returns 404 even when all three conditions hold and the page has not been turned off.

## Who can see who attested

Each attestation activity that a person caused records their user ID, their email address at the time, and the request’s IP address and user agent. Any key that covers the organization and holds `read:compliance_activities` or `read:org_audit` can read them, even after they leave the organization or their account is deleted. Deleting the organization does not remove these activities from the Activity Feed, which retains activities for 6 years. The organization’s own keys stop working when it is deleted.

Any key with both `read:compliance_org_data` and `read:compliance_user_data`, or `read:org_audit`, can read, in the endpoint’s `attested_by`, the user ID of the person who attested, where the endpoint returns it, even for attestations made before you had access.

These values are personal data; your copies outlive the person’s membership. Before you collect this data, tell the people who attest.

## What Anthropic stores when someone attests

Anthropic stores a control’s latest attestation and any comment saved with it. Anthropic stores attestations even if your organization uses customer-managed encryption keys, zero data retention for Claude Code, or a HIPAA-ready Enterprise plan. For retention, encryption, and limits on saving comments, see [Attestation retention and encryption](https://platform.claude.com/docs/en/manage-claude/compliance-security-posture/attestation-retention).