---
title: Attestation retention and encryption
url: https://platform.claude.com/docs/en/manage-claude/compliance-security-posture/attestation-retention
description: Look up what Anthropic stores when someone attests on the Security posture page, for how long, and how your data-handling settings apply.
---

This page lists the storage rules for [Security posture attestations](https://platform.claude.com/docs/en/manage-claude/compliance-security-posture/overview#attestations), which record how your organization stands on a security control.

## What Anthropic stores

Anthropic stores a control’s latest attestation in two parts: its fields and its comment.

The **fields** include:

* The control
* The attestation’s value: Completed, Accepted risk, or Failed
* When the attestation was made, and any end date
* The account of the person who attested
* In some cases, a copy of the current value of an [automatic or information-only control](https://platform.claude.com/docs/en/manage-claude/compliance-security-posture/overview#controls), taken when the person attested

The Security posture page in claude.ai can ask a question when someone attests. The **comment** is the written answer saved with the attestation.

## How long Anthropic stores an attestation

Anthropic stores the fields and the comment until someone clears the attestation or Anthropic deletes them along with your organization. Other events have these effects:

| Event | Fields | Comment |
| ----- | ----- | ----- |
| Someone attests again, unless the [save is refused](https://platform.claude.com/docs/en/manage-claude/compliance-security-posture/refused-saves) | Replaced | Kept, replaced, or deleted |
| The attestation [reaches its end date or ends automatically](https://platform.claude.com/docs/en/manage-claude/compliance-security-posture/overview#what-ends-an-attestation) | Kept | Kept |
| Your organization’s custom conversation retention period passes | Kept | Kept |
| The account of the person who attested is deleted | Kept without the person’s account | Kept |
| Security posture is [turned off or not available to your organization](https://platform.claude.com/docs/en/manage-claude/compliance-security-posture/overview#availability) | Kept | Kept |

While Security posture is turned off or not available, nobody can see or clear attestations or comments on the Security posture page.

If an error occurs while someone clears or replaces an attestation, its comment might stay stored.

The [Activity Feed](https://platform.claude.com/docs/en/manage-claude/compliance-activity-feed) can hold a separate record of who attested, which [never includes the comment](https://platform.claude.com/docs/en/manage-claude/compliance-security-posture/events-reference#what-the-feed-does-not-record). Clearing or replacing the attestation does not delete that record, and neither does deleting the account or your organization. For how long the feed keeps it, see [Who can see who attested](https://platform.claude.com/docs/en/manage-claude/compliance-security-posture/overview#who-can-see-who-attested).

## How data-handling settings apply

Anthropic stores attestations under each of the following data-handling settings. None of these settings shortens how long Anthropic stores the fields or a saved comment.

| Setting | Fields | Comment |
| ----- | ----- | ----- |
| [Customer-managed encryption keys](https://platform.claude.com/docs/en/manage-claude/cmek) (CMEK) | Stored, not encrypted with your key | Stored, encrypted with your key |
| [Zero data retention](https://code.claude.com/docs/en/zero-data-retention) (ZDR) for Claude Code | Stored | Stored |
| [HIPAA-ready Enterprise plan](https://support.claude.com/en/articles/13296973-hipaa-ready-enterprise-plans) | Stored | Usually [cannot be saved](https://platform.claude.com/docs/en/manage-claude/compliance-security-posture/attestation-retention#if-your-organization-cannot-save-comments). Any saved comment is stored. |

With CMEK, your key might not take effect as soon as you set it up. A comment saved before [your key takes effect](https://platform.claude.com/docs/en/manage-claude/cmek-how-it-works#when-your-key-takes-effect) stays under Anthropic’s key.

## If your organization cannot save comments

If your organization cannot save comments, the Security posture page displays no comment box and asks for no answer when someone attests. Some data-handling settings, such as those of a HIPAA-ready Enterprise plan, can have this effect. If you have such a setting, it applies even when you also use CMEK or ZDR for Claude Code.

A comment saved before those settings applied stays stored, but the page hides it. To protect a hidden comment, the page [usually refuses to save](https://platform.claude.com/docs/en/manage-claude/compliance-security-posture/refused-saves#if-your-organization-cannot-see-the-comment) when someone attests to that control again.

<Warning>
  An attestation made before those settings applied might have a hidden comment. Clearing the attestation deletes that comment, and attesting again can delete it if the save is not refused. If you might need the comment, contact your Anthropic account team first.
</Warning>