---
title: Check stored Security posture events against current results
url: https://platform.claude.com/docs/en/manage-claude/compliance-security-posture/check-events-against-results
description: Once a day, compare the attestation activities your SIEM has stored with the endpoint's current results and decide which mismatches need a person.
---

<Note>
  To enable the Compliance API, see [Set up the Compliance API](https://platform.claude.com/docs/en/manage-claude/compliance-api-access).
</Note>

The Activity Feed can deliver an activity late, and the endpoint keeps no history. So each source can show a change that the other does not. A daily comparison finds what your security information and event management (SIEM) store lacks. The feed does not record every change (see [What the feed does not record](https://platform.claude.com/docs/en/manage-claude/compliance-security-posture/events-reference#what-the-feed-does-not-record)). So an attestation can be older than the feed’s first activity for its security control. In rare cases, a change has no activity at all. If you only report current results, you do not need the check.

You need a Compliance Access Key that covers the organization, with `read:compliance_org_data` for the endpoint and `read:compliance_activities` for the Activity Feed, or `read:org_audit` for both.

## Run the check

Start each run after the day’s [daily re-read](https://platform.claude.com/docs/en/manage-claude/compliance-security-posture/send-events#re-read-15-days-once-a-day) completes, so that late activities are stored.

1. List the linked organizations with [List organizations](https://platform.claude.com/docs/en/manage-claude/compliance-org-data#list-organizations). You get the `uuid` of each.
2. [Call the endpoint](https://platform.claude.com/docs/en/manage-claude/compliance-security-posture/results-reference#request) once for each organization. You get a 200, or a 404 on every run for an organization that the endpoint does not serve (see [Security posture availability](https://platform.claude.com/docs/en/manage-claude/compliance-security-posture/overview#availability)). A 404 means the organization is not read on this run. Keep a list of the organizations that return a 200, each with the `evaluated_at` of its first 200: your first run for the organization.
3. Set aside what the [set-aside rules](https://platform.claude.com/docs/en/manage-claude/compliance-security-posture/check-events-against-results#set-aside-what-cannot-be-compared) list.
4. Group the organization’s remaining stored attestation activities by security control and take the newest by `created_at` for each. You get one activity for each control, or none.
5. For each control that is left, find its row in [the decision table](https://platform.claude.com/docs/en/manage-claude/compliance-security-posture/check-events-against-results#decide-what-each-mismatch-means). You get Match, Expected, or Look into.
6. Act on a Look into only when the next run that reads the organization shows it again; act on row 6 at once, and for rows 10 and 11 follow the [placeholder rules](https://platform.claude.com/docs/en/manage-claude/compliance-security-posture/check-events-against-results#keep-a-placeholder-where-the-two-sources-cannot-be-matched) instead. A run that did not read the organization neither counts nor restarts the wait.

Pace your calls and handle a 429 as [429 Too Many Requests](https://platform.claude.com/docs/en/manage-claude/compliance-errors#429-too-many-requests) describes; an organization whose calls fail after your retries is not read on this run, and a failed call is not a change.

## Match the fields

Match an entry in the response to a stored activity with these fields.

| In the response | In the activity | How they relate |
| ----- | ----- | ----- |
| `organization_id` | `organization_uuid` | The same value; the activity’s own `organization_id` has the `org_` prefix. |
| `controls[].id` | `control` | The same identifier, except as in [rule S2](https://platform.claude.com/docs/en/manage-claude/compliance-security-posture/check-events-against-results#set-aside-what-cannot-be-compared). |
| `attestation.attested_at` | `created_at` of the newest `attested`, `changed`, or `renewed` activity | The same time where the response shows the attestation; compare as times, not strings. |
| `status` | `status` | While the attestation is in effect, `attested_completed` pairs with `completed`, and `attested_accepted_risk` and `failed_check_accepted_risk` with `accepted_risk`; nothing pairs with `control_failed`. |

## Set aside what cannot be compared

Before you compare, set these aside.

| # | What | Rule |
| ----- | ----- | ----- |
| S1 | A stored attestation activity whose `action` is not `attested`, `changed`, `renewed`, `cleared`, or `lapsed` | Leave it out of the whole check; flag each new `action` value for review once. |
| S2 | A stored attestation activity that names `mdm_cowork_required_organization` | Count it as one for `mdm_chat_required_organization`. |
| S3 | A stored attestation activity whose control has no entry in the response | Nothing to compare; report the control as not in the response, never as Passed (`passed`). |
| S4 | An entry whose `status` is `descriptive`, `not_applicable`, or `not_evaluated` | Skip it; a run on which it is `not_evaluated` does not count for that control. |

## Decide what each mismatch means

Each control that is left fits exactly one row. In this table, treat a `null` `state` as `in_force`.

| # | Newest stored activity | Entry in the response | Verdict | What to do |
| ----- | ----- | ----- | ----- | ----- |
| 1 | `attested`, `changed`, or `renewed` | `attested_at` equals its `created_at`; `state` is `in_force`; `status` pairs with its value. | Match | Nothing. |
| 2 | `cleared` | `attestation` is `null`, except as in row 11. | Match | Nothing. |
| 3 | `lapsed`, with Accepted risk (`accepted_risk`) | `attestation` is `null` or has the earlier activity’s time with `state` `check_passing` or `setting_changed`. | Match | Nothing. |
| 4 | `lapsed`, with `completed` or `control_failed` | `attestation` is `null`. | Match | Nothing. |
| 5 | `attested`, `changed`, or `renewed` | `attested_at` equals its `created_at`; `state` is `review_due`, `check_passing`, or `setting_changed`. | Expected | Not in effect: act once on each new state, without waiting for an activity; a return to `in_force` resets this. |
| 6 | `attested`, `changed`, or `renewed`, with Completed (`completed`) and a `created_at` later than your first run | On the first run that compares the activity, `attestation` is `null`, and `status` is `failed` with a `current_value`. | Look into | The Security posture page may show a failing check as Passed: flag for review, with no wait. |
| 7 | `attested`, `changed`, or `renewed`, with `completed` | `attestation` is `null`; `status` is neither `not_attested` nor `failed` with a `null` `current_value`; row 6 does not fit. | Expected | Nothing to compare; the response never shows it. |
| 8 | `attested`, `changed`, or `renewed`, as Failed (`control_failed`) | `attestation` is `null`; `status` is one of three: `failed`; any status that the automatic check gives; or, from the end date (`review_date`, in UTC) on, `not_attested`. | Expected | Nothing to compare; act once when `status` leaves `failed` from the end date on. |
| 9 | `attested`, `changed`, or `renewed`, with `accepted_risk` | `attestation` is `null`, and `status` is `passed`, `matches_profile`, or `exceeds_baseline`. | Expected | Store a placeholder ([placeholder rule 7](https://platform.claude.com/docs/en/manage-claude/compliance-security-posture/check-events-against-results#keep-a-placeholder-where-the-two-sources-cannot-be-matched)). |
| 10 | None, or every stored activity is older than `attested_at` | `attestation` is present. | Look into | Follow the placeholder rules. |
| 11 | None, or one whose value is not `control_failed` | `current_value` is `null`, and `status` is `failed`. | Look into | Your store lacks an attestation as Failed (`control_failed`): follow the placeholder rules and act once when `status` leaves `failed`. |
| 12 | `attested`, `changed`, `renewed`, or `cleared`, newer than `attested_at`, with another activity from almost the same time | `attestation` is present. | Expected | Changes made at almost the same time can be stored in either order. |
| 13 | The same, with no such second activity | `attestation` is present. | Look into | Contact Anthropic support, once. |
| 14 | `attested`, `changed`, or `renewed` | `attested_at` equals its `created_at`; `state` is `in_force`; `status` does not pair with its value. | Look into | Contact Anthropic support, once. |
| 15 | `attested`, `changed`, or `renewed`; no earlier row fits | `attestation` is `null`. | Look into | Most likely cleared: store a placeholder ([placeholder rule 7](https://platform.claude.com/docs/en/manage-claude/compliance-security-posture/check-events-against-results#keep-a-placeholder-where-the-two-sources-cannot-be-matched)) and flag for review once. |
| 16 | None | `attestation` is `null`, and row 11 does not fit. | Match | Nothing. |
| 17 | Any other | Any other. | Look into | Flag for review once. |

## Keep a placeholder where the two sources cannot be matched

A placeholder stands in for what one of the two sources lacks, and you keep it apart from your stored activities. For rows 10 and 11, read the feed again, and store and flag the placeholder only if nothing arrives within 15 days, the reach of the [daily re-read](https://platform.claude.com/docs/en/manage-claude/compliance-security-posture/send-events#re-read-15-days-once-a-day). On your first run, store it at once, with no review.

Row 10 placeholders, keyed on the control and `attested_at`:

1. Read again from your newest stored activity for the control, or from `attested_at` inclusive if you have stored none; the 15 days count from `attested_at`. Build the placeholder from the entry, marked as having no activity; in the decision table, read it as an `attested` activity at that `attested_at` whose value pairs with its `status`, if any.
2. On each run that shows the attestation, update its `status` and `state`.
3. When an activity arrives whose `created_at` equals that `attested_at`, replace the placeholder with it.
4. When two runs in a row do not show the attestation, resolve the placeholder; flag that for review unless a newer stored activity or an unresolved row 10 mismatch for the control explains it, or both runs show `descriptive`.
5. A run that did not read the organization, or shows `not_evaluated`, neither counts toward nor restarts those two runs.
6. If the attestation shows again, reopen the same placeholder.

Row 9, 11, and 15 placeholders, keyed on the control alone:

7. For row 11, the 15 days count from the first run that shows the `status`. While the placeholder is unresolved, flag nothing more for that control; resolve it when a newer activity arrives, the attestation shows, or two runs in a row fit another row.
8. When a row 9 placeholder resolves because the attestation shows as `failed_check_accepted_risk`, flag it for review once: the risk is in effect.

## Worked example

These two runs read the organization in the [response sample](https://platform.claude.com/docs/en/manage-claude/compliance-security-posture/results-reference#response) on the Results reference; run 1 is your first run.

* Run 1, `directory_sync_enabled`. Stored: `attested`, `accepted_risk`, created at `2026-10-20T15:04:00.220114Z`. Response: `failed_check_accepted_risk`, `in_force`, the same `attested_at`. Row 1: Match.
* Run 1, `allowed_invite_domains`. Stored: nothing. Response: `descriptive`, `attestation` `null`. Rule S4: set aside.
* Run 1, `oauth_conditional_access`. Stored: nothing. Response: an `attestation` with `state` `review_due`. Row 10: Look into. On your first run, store a placeholder at once, with no review.
* Run 2, `oauth_conditional_access`. Placeholder: the one from run 1. Response: the same. Row 5: Expected. Act once on `review_due`.

## What the check cannot find

The daily check cannot find a missing activity for an attestation that the response leaves out on an automatic control. The response gives no sign of such an attestation, or only the `status` `failed`, which looks like the status the automatic check gives.

## When an organization stops answering

An organization that has returned a 200 and then returns a 404 on several runs in a row needs a person, once. Ask someone with access to the Security posture page whether the page was turned off for the organization (see [Security posture availability](https://platform.claude.com/docs/en/manage-claude/compliance-security-posture/overview#availability)). If the page was not turned off, contact your Anthropic representative. The organization might have been deleted, or your access, Security posture, or the endpoint might have ended for the organization. Whatever the cause, resolve the organization’s placeholders and unresolved mismatches with no review, keep calling the organization, and reopen them if the organization returns a 200.