---
title: Detect changes in Security posture
url: https://platform.claude.com/docs/en/manage-claude/compliance-security-posture/detect-changes
description: "Start from sample detection rules for Security posture activities in your SIEM: accepted risks, controls attested as Failed, unexpected editors, bursts of changes, and attestations that end automatically."
---

<Note>
  To enable the Compliance API, see [Set up the Compliance API](https://platform.claude.com/docs/en/manage-claude/compliance-api-access).
</Note>

These sample rules alert on changes in your organization’s [Security posture](https://platform.claude.com/docs/en/manage-claude/compliance-security-posture/overview), using the activities that the Compliance API Activity Feed records. They assume that your security information and event management (SIEM) system stores these activities, as [Send Security posture events to your SIEM](https://platform.claude.com/docs/en/manage-claude/compliance-security-posture/send-events) describes.

## Before you write a rule

Each rule is a plain description and a query in no particular query language.

* Queries use the Activity Feed’s field names, plus `stored_at`, this page’s name for when you stored an activity. Any other name is your own list or alias.
* Before a rule counts activities, deduplicate them by `id`.
* Unless a rule says otherwise, run it over the time since its last completed run, by `stored_at`, not `created_at`, because an activity can arrive late; queries leave that range out.
* Write rules that fire on an activity you stored, never on the absence of one. An activity you have not stored may be late, or may be a change [the feed does not record](https://platform.claude.com/docs/en/manage-claude/compliance-security-posture/events-reference#what-the-feed-does-not-record). To compare stored activities with current results, see [Check stored Security posture events against current results](https://platform.claude.com/docs/en/manage-claude/compliance-security-posture/check-events-against-results).

## Attestation rules

These five rules read [`org_security_control_attestation_updated`](https://platform.claude.com/docs/en/manage-claude/compliance-security-posture/events-reference#attestation-activity) activities.

### A risk was accepted

Alert when someone accepts the risk (`accepted_risk`) of not meeting a security control, so that a second person can review the decision.

```sql
type == "org_security_control_attestation_updated"
AND status == "accepted_risk"
AND actor.type != "system_actor"
```

The rule leaves out a `system_actor`, because an automatic change, such as an attestation that ended (`lapsed`), keeps the `status` but is not an acceptance.

### A control was attested as Failed

Alert when someone attests to a control as Failed (`control_failed`), so that someone follows up on the control.

```sql
type == "org_security_control_attestation_updated"
AND status == "control_failed"
AND actor.type != "system_actor"
```

The rule leaves out a `system_actor` for the same reason as [A risk was accepted](https://platform.claude.com/docs/en/manage-claude/compliance-security-posture/detect-changes#a-risk-was-accepted).

### Someone outside an allowlist changed an attestation

Alert when an attestation is recorded, changed, saved again, or cleared by someone not on your list of people who manage attestations. Keep their `user_id` values (`allowed_user_ids`) in your SIEM.

```sql
type == "org_security_control_attestation_updated"
AND actor.type != "system_actor"
AND NOT (actor.type == "user_actor" AND actor.user_id IN allowed_user_ids)
```

* Any actor other than a listed `user_actor` or a `system_actor` fires the rule.
* Key the list on `actor.user_id`: `actor.email_address` is the address the person had when the activity was recorded ([Correlate with your SIEM](https://platform.claude.com/docs/en/manage-claude/compliance-integration-patterns#correlate-with-your-siem)).

### One person made many attestation changes

Alert when one person makes more attestation changes in a short time than is usual for your organization. The threshold of 10 and the 1-hour window are examples; choose both from your own activity.

```sql
type == "org_security_control_attestation_updated"
AND actor.type == "user_actor"
| group by organization_uuid, actor.user_id over a sliding 1 hour of created_at
| where count(distinct id) >= 10
```

* Alert only for a group that holds an activity stored since the rule’s last run, and count over every activity that you stored, so that a late activity joins a burst whose other activities you stored earlier.
* Counting by `created_at` measures the person’s pace, not your ingestion’s.

### An attestation ended automatically

Treat a `lapsed` activity as a prompt to review the control that it names.

```sql
type == "org_security_control_attestation_updated"
AND action == "lapsed"
```

A [`lapsed` activity](https://platform.claude.com/docs/en/manage-claude/compliance-security-posture/events-reference#what-a-lapsed-activity-means) means that the control’s check result or its current value differs from the one the attestation was saved on, not that an end date (`review_date`) passed. It can come late.

## Keep rules working as values change

New values can appear in any of these fields.

* Identify automatic changes by `actor.type`, not by the value of `actor.service`.
* Do not drop activities whose `control`, `action`, or `status` value a rule does not list; a new `action` value can record an acceptance. See [Security posture events reference](https://platform.claude.com/docs/en/manage-claude/compliance-security-posture/events-reference).

## Test a rule

To see [the allowlist rule](https://platform.claude.com/docs/en/manage-claude/compliance-security-posture/detect-changes#someone-outside-an-allowlist-changed-an-attestation) fire, choose someone who can attest and who is not on your list. Have that person attest to a control that has no attestation and whose result no one relies on, then clear it. Until it is cleared, the attestation can change that control’s result. Both activities can take a while to reach the Activity Feed.

If you store these activities as Open Cybersecurity Schema Framework (OCSF) events, [Map Security posture events to OCSF](https://platform.claude.com/docs/en/manage-claude/compliance-security-posture/ocsf-mapping) maps their fields.