---
title: Map Security posture events to OCSF
url: https://platform.claude.com/docs/en/manage-claude/compliance-security-posture/ocsf-mapping
description: Map each Security posture activity in the Compliance API to its Open Cybersecurity Schema Framework (OCSF) class and attributes before you store it.
---

<Note>
  To enable the Compliance API, see [Set up the Compliance API](https://platform.claude.com/docs/en/manage-claude/compliance-api-access).
</Note>

The [Open Cybersecurity Schema Framework](https://schema.ocsf.io/) (OCSF) is an open schema for security events. Apply this mapping to [Security posture](https://platform.claude.com/docs/en/manage-claude/compliance-security-posture/overview) activities in your own pipeline, after you read them and before you store them. To ingest them into your security information and event management (SIEM) system, start at [Send Security posture events to your SIEM](https://platform.claude.com/docs/en/manage-claude/compliance-security-posture/send-events).

## OCSF version

This mapping uses OCSF 1.6.0. If you validate against another version, check the attributes on this page against that version. For example, in OCSF 1.7.0, `metadata.uid` is the identifier of the OCSF event itself, and `metadata.original_event_uid` holds the identifier from the source. OCSF 1.9.0 deprecates `actor.app_name` in favor of `actor.application`.

## Attributes for every Security posture activity

Map these fields on every event.

| Activity field | OCSF attribute | Note |
| ----- | ----- | ----- |
| `id` | `metadata.uid` | Copy unchanged. |
| `type` | `metadata.event_code` | Copy unchanged. |
| `created_at` | `time` | Convert the RFC 3339 string to milliseconds since the Unix epoch and truncate to a whole number. |
| `created_at` | `metadata.original_time` | Copy the string unchanged. |
| None | `metadata.logged_time` | The time at which you stored the activity (`stored_at` on [Detect changes in Security posture](https://platform.claude.com/docs/en/manage-claude/compliance-security-posture/detect-changes#before-you-write-a-rule)), in milliseconds since the Unix epoch. |
| `organization_uuid` | `metadata.tenant_uid` | Copy unchanged. |
| `organization_id` | `unmapped.organization_id` | Copy unchanged. |
| None | `metadata.version` | Constant: `1.6.0`. |
| None | `metadata.product.vendor_name` | Constant: `Anthropic`. |
| None | `metadata.product.name` | Constant: `Compliance API`. |
| None | `type_uid` | `class_uid * 100 + activity_id`. |
| None | `severity_id` | Set to `1` (Informational) on every event and set an alert’s priority in the [detection rule](https://platform.claude.com/docs/en/manage-claude/compliance-security-posture/detect-changes) that raises it. |

Put every field that has no OCSF attribute in the `unmapped` object under its Activity Feed name, including fields that your handler does not recognize. Where a field is absent or `null`, leave out the OCSF attribute.

Map the `actor` object:

| Activity field | OCSF attribute | Note |
| ----- | ----- | ----- |
| None | `metadata.profiles` | Add `host`, the OCSF profile (an optional attribute set) that carries `actor`. |
| `actor.type` | `unmapped.actor.type` | Copy unchanged. |
| `actor.user_id` | `actor.user.uid` | `user_actor` only. |
| `actor.email_address` | `actor.user.email_addr` | `user_actor` only. |
| `actor.ip_address` | `src_endpoint.ip` | `user_actor` only. |
| `actor.user_agent` | `http_request.user_agent` | `user_actor` only. |
| `actor.service` | `actor.app_name` | `system_actor` only. |

## Attestation activities: Entity Management

Map an [`org_security_control_attestation_updated`](https://platform.claude.com/docs/en/manage-claude/compliance-security-posture/events-reference#attestation-activity) activity to the OCSF Entity Management class (3004). Entity Management events report an operation on a managed entity, here the organization’s attestation for a security control.

| Activity field | OCSF attribute | Note |
| ----- | ----- | ----- |
| None | `class_uid` | Constant: `3004` (Entity Management). |
| None | `category_uid` | Constant: `3` (Identity & Access Management). |
| `action` | `activity_id` | From the table of `action` values that follows. |
| `action` | `unmapped.action` | Copy unchanged, because two `action` values share one `activity_id`. |
| None | `entity.type_id` | Constant: `99` (Other). |
| None | `entity.type` | Constant: `Security control attestation`. |
| `control` | `entity.uid` | Copy unchanged. |
| `status` | `entity.data.status` | Copy unchanged: the attestation’s value. |
| `review_date` | `entity.data.review_date` | Copy unchanged: the attestation’s end date. |
| `previous_status` | `unmapped.previous_status` | Copy unchanged: the attestation’s value before the change. |

Do not map `status` to `status_id` or to any pass or fail value: an attestation is a person’s statement about a control, not the result of a check.

| `action` | `activity_id` | `type_uid` |
| ----- | ----- | ----- |
| `attested` | `1` (Create) | `300401` |
| `changed` | `3` (Update) | `300403` |
| `renewed` | `3` (Update) | `300403` |
| `cleared` | `4` (Delete) | `300404` |
| `lapsed` | `11` (Deactivate) | `300411` |
| Any other value | `99` (Other) | `300499` |

For `99` (Other), set `activity_name` to the `action` value.

An `attested` activity maps to an event like this one, with sample values:

```json
{
  "class_uid": 3004,
  "category_uid": 3,
  "activity_id": 1,
  "type_uid": 300401,
  "severity_id": 1,
  "time": 1794495872517,
  "metadata": {
    "version": "1.6.0",
    "profiles": ["host"],
    "uid": "activity_01Kp5RvNd8Wc3TgMy6BxQf4Z",
    "event_code": "org_security_control_attestation_updated",
    "original_time": "2026-11-12T15:04:32.517208Z",
    "logged_time": 1794495910000,
    "tenant_uid": "91012d09-e48b-438e-a489-1bebfd8fa6f9",
    "product": { "vendor_name": "Anthropic", "name": "Compliance API" }
  },
  "actor": {
    "user": {
      "uid": "user_01TuVwXyZaBcDeFgH2JkLmN4",
      "email_addr": "admin@example.com"
    }
  },
  "src_endpoint": { "ip": "192.0.2.34" },
  "http_request": { "user_agent": "ExampleBrowser/1.0" },
  "entity": {
    "type_id": 99,
    "type": "Security control attestation",
    "uid": "mdm_chat_required_organization",
    "data": { "status": "completed" }
  },
  "unmapped": {
    "action": "attested",
    "actor": { "type": "user_actor" },
    "organization_id": "org_01JuY4bkwkH1x4PodBJaWmh2"
  }
}
```