---
title: Refused saves on the Security posture page
url: https://platform.claude.com/docs/en/manage-claude/compliance-security-posture/refused-saves
description: Learn why the Security posture page refuses to save an attestation and what to do first for each message.
---

You see a message about an attestation’s comment on the Security posture page in claude.ai. The sections that follow list each message and say why the page refuses the save and what to do first.

## Find your message

These messages look alike. What claude.ai displays can differ in wording or in language from the quotations in the table and after it. You can tell the messages apart by what they say and by when they appear.

| The message says | When you see it | What to do first |
| ----- | ----- | ----- |
| “This control’s attestation has a comment that this page no longer shows for your organization” (see [If your organization cannot see the comment](https://platform.claude.com/docs/en/manage-claude/compliance-security-posture/refused-saves#if-your-organization-cannot-see-the-comment)) | Only after you click **Attest** in the dialog box. Nothing appears on the attestation before that. | Contact your Anthropic account team. Do not try the save again or ask another member to. Do not clear the attestation first. |
| “This attestation may have a comment that couldn’t be loaded.” (see [If a comment could not be loaded](https://platform.claude.com/docs/en/manage-claude/compliance-security-posture/refused-saves#if-a-comment-could-not-be-loaded)) | On the attestation and in the dialog box, where you cannot click **Attest**. | Reload the page and try again. Do not clear the attestation. |

While you wait for an answer, the attestation’s end date still arrives (see [After a refused save](https://platform.claude.com/docs/en/manage-claude/compliance-security-posture/refused-saves#after-a-refused-save)). If the end date arrives, the attestation ends, and Anthropic keeps storing the attestation and its comment.

For an accepted risk on an automatic control or an information-only control, these messages use other words. They say “accepted risk” in place of “attestation” and “reason” in place of “comment.”

The page can also refuse a save for other causes and with other messages. These sections do not cover them.

For attestations, comments, and end dates, see [Security posture in the Compliance API](https://platform.claude.com/docs/en/manage-claude/compliance-security-posture/overview).

## After a refused save

The page refuses these saves on purpose because saving might delete a comment that is hidden from you. The refusal is the same whether you select another value or renew with the same value.

The following holds for each of these messages:

* A refused save leaves the attestation as it was.
* The [Activity Feed](https://platform.claude.com/docs/en/manage-claude/compliance-activity-feed) records no activity for the refused save.
* If the attestation has an end date, a refused renewal does not move that date, so the attestation ends when that date arrives. See [What ends an attestation](https://platform.claude.com/docs/en/manage-claude/compliance-security-posture/overview#what-ends-an-attestation).
* The arrival of the end date does not end a refusal.

## If your organization cannot see the comment

Contact your Anthropic account team. The message itself asks you to do this before you clear the attestation.

Some organizations [cannot save comments](https://platform.claude.com/docs/en/manage-claude/compliance-security-posture/attestation-retention#if-your-organization-cannot-save-comments) because of their data-handling settings. A comment saved before those settings applied stays stored with its attestation, but the page hides it.

Do not try the save again, and do not ask another member to try it:

* The page can refuse the save again. A reload does not end the refusal, and the refusal can apply to every member who can attest, an Owner included.
* In some cases, the page does not refuse the save. Then, saving the attestation again can delete the comment without showing it first.

Nobody in your organization can read the comment on the page, in the report that you download from it, or through the Compliance API.

<Warning>
  Clearing deletes the hidden comment and ends an attestation that is still in effect. The deletion cannot be undone.
</Warning>

Clearing the attestation ends the refusal at those costs. See [Before you clear an attestation](https://platform.claude.com/docs/en/manage-claude/compliance-security-posture/refused-saves#before-you-clear-an-attestation).

## If a comment could not be loaded

Reload the page and try again.

<Warning>
  Do not clear the attestation. Clearing might not end the message, which can then still be on every attestation. It also deletes any comment on the attestation, and the deletion cannot be undone.
</Warning>

The message appears on every attestation with or without a comment, and it does not depend on your role. An Owner might get the message too.

The message has more than one cause:

* The page could not load the comments for you. A reload can end the message. Another member might load the page without it.
* The page cannot load one stored comment. The page loads all of your organization’s comments together, so every member then gets the message. A reload might not end it. The page does not indicate which comment that is.

If the message stays after a reload, the warning still holds. Contact your Anthropic account team. To help tell the causes apart, ask another member who can attest whether that member gets the message too.

For the other costs of clearing, see [Before you clear an attestation](https://platform.claude.com/docs/en/manage-claude/compliance-security-posture/refused-saves#before-you-clear-an-attestation).

## Before you clear an attestation

<Warning>
  Clearing an attestation deletes its comment, including a comment that you cannot see. This cannot be undone.
</Warning>

Clearing also ends an attestation that is still in effect. Afterward, the page does not always offer a way to attest on the control again.

A member who can attest on the page can clear an attestation. For the roles, see the table in [Roles for the Security posture page](https://platform.claude.com/docs/en/manage-claude/compliance-security-posture/roles#how-it-works).

In the control’s details, **Clear attestation** is in the actions menu at the end of the attestation’s line. Some attestations have a button with a trash icon in place of the menu. An attestation that has ended on an automatic control or an information-only control is one of them.

The page asks you to confirm. Except in the case after this list, the confirmation depends on the message that you got:

* If your organization cannot see the comment, the confirmation does not mention the comment.
* If a comment could not be loaded, the confirmation adds “Clearing also deletes any comment that couldn’t be loaded.” For an accepted risk on an automatic control or an information-only control, it says “reason.”

One case is different. The attestation has the value Accepted risk or Failed and is on an automatic control. A note on the attestation says that the attestation is not in effect because the control’s check passes. In this case, the confirmation does not depend on the message that you got. It says that any comment saved with the attestation will be deleted and that clearing cannot be undone. It does not add the sentence about a comment that could not be loaded. For an accepted risk, it says “reason” in place of “comment.”

The Activity Feed records the clear. The activity does not indicate that the clear deleted a comment.