---
title: Roles for the Security posture page
url: https://platform.claude.com/docs/en/manage-claude/compliance-security-posture/roles
description: Learn what each role lets a member do on the Security posture page and who can read, change, and delete its comments.
---

You might want a member of your organization to attest on the Security posture page in claude.ai without making that member an Owner. A custom role can do that.

A member’s role determines whether the member can see the page, attest on it, or turn it off and on. A member’s role does not change which comments the page displays to that member. For controls, attestations, comments, and end dates, see [Security posture in the Compliance API](https://platform.claude.com/docs/en/manage-claude/compliance-security-posture/overview).

Use the table in [How it works](https://platform.claude.com/docs/en/manage-claude/compliance-security-posture/roles#how-it-works) to choose a role for a member. A role gives access to the page only if Security posture is available to your organization. See [Security posture availability](https://platform.claude.com/docs/en/manage-claude/compliance-security-posture/overview#availability).

In claude.ai, the [Security posture](https://claude.ai/admin-settings/security-center) item under **Organization settings** opens a page headed **Security Center**.

## How it works

You can let a member attest on the page without letting that member turn the page off. What a member can do on the page depends on where the member’s access comes from.

You set up custom roles on the [Roles settings](https://claude.ai/admin-settings/roles) page under **Organization settings** in claude.ai and assign them to groups there. If custom roles there have a **Security posture** row on their **Admin permissions** tab, that row can give a custom role access to the page. A custom role gives access to the page only to a member whose role type on the Members page is **Custom**. To a member with another role type, such as **User** or **Admin**, custom roles give no access to the page.

The **Security posture** row is not available in organizations on a [HIPAA-ready Enterprise plan](https://support.claude.com/en/articles/13296973-hipaa-ready-enterprise-plans).

These names come from the **Admin permissions** tab:

* **Owner access** is a row on the tab.
* **Can view** and **Can manage** are settings in the tab’s **Security posture** row.

For each source of a member’s access, the following table shows what the member can do on the page. The last four columns show whether the member can see the page, attest on it, clear an attestation, and turn the page off and on. If more than one row fits a member, the first of those rows applies.

| Access comes from | See | Attest | Clear | Turn off and on |
| ----- | ----- | ----- | ----- | ----- |
| **Owner**, **Primary owner**, or a custom role with **Owner access** | Yes | Yes | Yes | Yes |
| **Can manage** | Yes | Yes | Yes | No |
| **Can view** | Yes | No | No | No |

Whatever gives a member access, the member must hold that role in your organization, not in its [parent organization](https://platform.claude.com/docs/en/manage-claude/compliance-api#how-the-compliance-api-works).

A member whose roles give none of this access cannot see the page.

If custom roles have no **Security posture** row, only these roles give access to the page: **Owner**, **Primary owner**, and custom roles with **Owner access**.

When the Compliance API answers a call, it does not check any member’s access to the page. See [Security posture in the Compliance API](https://platform.claude.com/docs/en/manage-claude/compliance-security-posture/overview).

## Turning the page off and on

<Warning>
  After you turn the page off, the Compliance API’s Security posture endpoint returns 404 for your organization until the page is turned on. See [Security posture availability](https://platform.claude.com/docs/en/manage-claude/compliance-security-posture/overview#availability).
</Warning>

**Turn off Security Center** is in the actions menu at the end of the page’s header row.

While the page is turned off, every member who can see the page gets no results and sees **Security Center is off**. The rest depends on the member:

* A member who can turn the page off and on also sees a **Turn on** button.
* A member whose only access to the page comes from the **Security posture** row gets no **Turn on** button. A notice tells that member to ask an organization owner to turn the page on.

Although the notice names an organization owner, a Primary owner or a member whose custom role has **Owner access** can also turn the page on.

## Who can read, change, and delete comments

A member with **Can view** or **Can manage** sees every comment that the page displays to an Owner, including:

* Comments that other members saved
* Any comment saved before the member got access to the page
* What the page calls “reasons”: comments on an accepted risk for an automatic control or an information-only control

When you give a member **Can view** or **Can manage**, you give that member access to all of these comments.

A member with **Can manage** can also replace and delete comments, including comments that other members saved. See [Attestation retention and encryption](https://platform.claude.com/docs/en/manage-claude/compliance-security-posture/attestation-retention).

<Warning>
  Clearing an attestation deletes its comment, whoever clears it. The deletion cannot be undone. For the other costs of a clear, see [Before you clear an attestation](https://platform.claude.com/docs/en/manage-claude/compliance-security-posture/refused-saves#before-you-clear-an-attestation).
</Warning>

The page can refuse to save an attestation because of its comment. Role does not affect these refusals, so they also apply to an Owner. See [Refused saves on the Security posture page](https://platform.claude.com/docs/en/manage-claude/compliance-security-posture/refused-saves).