---
title: Security posture events reference
url: https://platform.claude.com/docs/en/manage-claude/compliance-security-posture/events-reference
description: "Look up the Activity Feed activities that record changes on the Security posture page: their fields and values, an example of each, and what the feed does not record."
---

<Note>
  To enable the Compliance API, see [Set up the Compliance API](https://platform.claude.com/docs/en/manage-claude/compliance-api-access).
</Note>

The [Activity Feed](https://platform.claude.com/docs/en/manage-claude/compliance-activity-feed) records changes to attestations on the [Security posture](https://platform.claude.com/docs/en/manage-claude/compliance-security-posture/overview) page as the activities that this page describes. To ingest them into a security information and event management (SIEM) system, start at [Send Security posture events to your SIEM](https://platform.claude.com/docs/en/manage-claude/compliance-security-posture/send-events). Pass through any value of `control`, `action`, or another field that this page does not list, ignore unexpected fields, and treat a missing key and a `null` value alike. [Understand the Activity object](https://platform.claude.com/docs/en/manage-claude/compliance-activity-feed#understand-the-activity-object) covers the standard fields and unknown types.

You need a Compliance Access Key that covers the organization, with the `read:compliance_activities` or `read:org_audit` scope.

## Attestation activity

An `org_security_control_attestation_updated` activity records that someone recorded, changed, saved again, or cleared the organization’s attestation for a security control, or that the attestation ended automatically. Its `created_at` is the time of a person’s change or, for an automatic one, the time at which the change was recorded, which can be later than the change. Its `actor` is a `user_actor` for a person’s change and a `system_actor` for an automatic one, such as `lapsed`.

### Fields

This type adds the following fields, where `status` is the attestation’s value and `review_date` is its end date.

| Field | Type | Description |
| ----- | ----- | ----- |
| `control` | string | The identifier of the security control that the attestation applies to, for example, `oauth_conditional_access`; treat it as an opaque string. |
| `action` | string | What changed, as one of the [`action` values](https://platform.claude.com/docs/en/manage-claude/compliance-security-posture/events-reference#action-values). |
| `status` | string | The attestation’s value: Completed (`completed`), Accepted risk (`accepted_risk`), or attested as Failed (`control_failed`); absent when the attestation was cleared. |
| `previous_status` | string | The attestation’s value before this change, one of the same three; absent when `action` is `attested`. |
| `review_date` | string | The UTC day (ISO 8601 date) on which the attestation is due to end; absent if it was saved with no end date or cleared. |

On an information-only control, the value Reviewed is recorded as `completed`.

### `action` values

| `action` | Meaning |
| ----- | ----- |
| `attested` | An attestation was recorded for a control that had none. |
| `changed` | An attestation was saved again with another value. |
| `renewed` | An attestation was saved again with the same value. |
| `cleared` | A person cleared an attestation. |
| `lapsed` | An attestation ended automatically, not by a person. |

On or before October 23, 2026 (UTC), a `changed` activity can also record a save with the same value. Such an activity has a `created_at` on or before that day and a `status` that equals `previous_status`.

On `renewed` and `lapsed` activities, `status` equals `previous_status`. A save with the same value after a `lapsed` activity is recorded as `renewed`, not `attested`.

### What a `lapsed` activity means

A `lapsed` activity means that the check result or the control’s current value differs from the one the attestation was saved against; the current value can change with no setting changed, for example when Anthropic rewords it. `status` is the value that ended: any of the three. An attestation of a manual control never gets a `lapsed` activity. The activity can come later than the change that caused it.

### Example

```json
{
  "id": "activity_01Hq7ZtYc4Vb2NmKx8RsPd3W",
  "type": "org_security_control_attestation_updated",
  "created_at": "2026-10-20T15:04:00.220114Z",
  "organization_id": "org_01JuY4bkwkH1x4PodBJaWmh2",
  "organization_uuid": "91012d09-e48b-438e-a489-1bebfd8fa6f9",
  "actor": {
    "type": "user_actor",
    "email_address": "priya@example.com",
    "user_id": "user_01WxYzAbCdEfGhJkMnPqRsTu",
    "ip_address": "192.0.2.34",
    "user_agent": "Mozilla/5.0..."
  },
  "control": "directory_sync_enabled",
  "action": "attested",
  "status": "accepted_risk"
}
```

## What the feed does not record

Do not read the absence of an activity as a sign that nothing changed. For current results, see [Security posture results reference](https://platform.claude.com/docs/en/manage-claude/compliance-security-posture/results-reference); its endpoint can omit a control that an activity names.

* Changes from before the [Activity Feed](https://platform.claude.com/docs/en/manage-claude/compliance-activity-feed) began recording these activities for the organization, or while the Compliance API was off. The feed never adds activities for them later.
* Rarely, a change of any kind.
* Every end date that arrives: not all get an activity, so do not wait for one.
* Each time the Security posture page is turned off or on: do not rely on a [detection rule](https://platform.claude.com/docs/en/manage-claude/compliance-security-posture/detect-changes) to detect it.
* Comments saved with an attestation, or any mark that one exists. Changing a comment takes a new save, which the feed records like any other save with the same value (see [`action` values](https://platform.claude.com/docs/en/manage-claude/compliance-security-posture/events-reference#action-values)).
* Which kind of control an attestation is for: automatic, manual, or information-only.
* Every change that could end an attestation: not all get a `lapsed` activity.