---
title: Security posture results reference
url: https://platform.claude.com/docs/en/manage-claude/compliance-security-posture/results-reference
description: "Look up the Compliance API endpoint that returns an organization's current Security posture results: the request, the response fields, what each status means, and the errors."
---

<Note>
  To enable the Compliance API, see [Set up the Compliance API](https://platform.claude.com/docs/en/manage-claude/compliance-api-access).
</Note>

This endpoint returns an entry for most of an organization’s security controls, evaluated at the time of the request. Each entry’s `attestation` field holds the control’s [Security posture attestation](https://platform.claude.com/docs/en/manage-claude/compliance-security-posture/overview#attestations) or `null`. A `null` does not prove that nobody attested: [How an attestation shows in the response](https://platform.claude.com/docs/en/manage-claude/compliance-security-posture/results-reference#how-an-attestation-shows-in-the-response) lists which attestations the response shows. You need a Compliance Access Key that covers the organization, with the `read:compliance_org_data` or `read:org_audit` scope. [Security posture availability](https://platform.claude.com/docs/en/manage-claude/compliance-security-posture/overview#availability) says which organizations can be read.

## Request

Send a `GET` request to `/v1/compliance/organizations/{organization_id}/security_posture`. Each call reads one organization, and the response is not paginated. The endpoint has no subresources, such as one for a single control or for a summary.

```bash cURL
curl --fail-with-body -sS \
  "https://api.anthropic.com/v1/compliance/organizations/91012d09-e48b-438e-a489-1bebfd8fa6f9/security_posture" \
  -H "x-api-key: $ANTHROPIC_COMPLIANCE_ACCESS_KEY" \
  -H "anthropic-version: 2026-10-21"
```

| Item | Rule |
| ----- | ----- |
| `organization_id` | The `uuid` of a [linked organization](https://platform.claude.com/docs/en/manage-claude/compliance-api#how-the-compliance-api-works) from [List organizations](https://platform.claude.com/docs/en/manage-claude/compliance-org-data#list-organizations); any other value returns 404. |
| Key | A [key for the parent organization](https://platform.claude.com/docs/en/manage-claude/compliance-api-access#set-up-the-compliance-api) can name any linked organization, and a key for a single organization can name only that organization. |
| `anthropic-version` | Required; a request without it returns 400. |
| Query parameters | None; a request with any query parameter returns 400. |

## Response

The following abridged example shows four of the controls that a response can contain. It is the response to a key that holds `read:compliance_org_data` and `read:compliance_user_data`.

```json Response
{
  "type": "security_posture",
  "organization_id": "91012d09-e48b-438e-a489-1bebfd8fa6f9",
  "evaluated_at": "2027-02-09T09:00:02.417305Z",
  "comments_status": "not_enabled",
  "controls": [
    {
      "id": "sso_enabled",
      "display_name": "Single sign-on (SSO)",
      "section": "identity_access",
      "setting_name": "sso_enabled",
      "status": "passed",
      "rating": "passed",
      "current_value": "On",
      "desired_state": "On",
      "attestation": null
    },
    {
      "id": "directory_sync_enabled",
      "display_name": "Directory sync (SCIM)",
      "section": "identity_access",
      "setting_name": "directory_sync_enabled",
      "status": "failed_check_accepted_risk",
      "rating": "passed",
      "current_value": "Off",
      "desired_state": "On",
      "attestation": {
        "state": "in_force",
        "attested_at": "2026-10-20T15:04:00.220114Z",
        "comment": null,
        "attested_by": {
          "type": "user_actor",
          "user_id": "user_01WxYzAbCdEfGhJkMnPqRsTu"
        }
      }
    },
    {
      "id": "allowed_invite_domains",
      "display_name": "Allowed email domains",
      "section": "identity_access",
      "setting_name": "allowed_invite_domains",
      "status": "descriptive",
      "rating": "descriptive",
      "current_value": "example.com",
      "desired_state": null,
      "attestation": null
    },
    {
      "id": "oauth_conditional_access",
      "display_name": "OAuth conditional access on connected SaaS",
      "section": "connectors_integrations",
      "setting_name": null,
      "status": "not_attested",
      "rating": "not_attested",
      "current_value": null,
      "desired_state": "Completed",
      "attestation": {
        "state": "review_due",
        "attested_at": "2026-11-02T09:30:00.008771Z",
        "comment": null,
        "attested_by": {
          "type": "user_actor",
          "user_id": "user_01AbCdEfGhJkLmNpQrStUvWx"
        }
      }
    }
  ]
}
```

Every field is always present, and a field with no value is `null`, never left out. A time has either no fractional digits or six, so compare times as times, not as strings.

### Top-level fields

| Field | Type | Description |
| ----- | ----- | ----- |
| `type` | string | Always `security_posture`. |
| `organization_id` | string | The organization’s UUID. |
| `evaluated_at` | string (RFC 3339, UTC) | The time at which every control was evaluated. |
| `comments_status` | string | Whether attestation comments were read; see [Who attested, and comments](https://platform.claude.com/docs/en/manage-claude/compliance-security-posture/results-reference#who-attested-and-comments). |
| `controls` | array of objects | The organization’s controls, never empty. |

### `controls[]` fields

| Field | Type | Description |
| ----- | ----- | ----- |
| `id` | string | The control’s identifier, which is the same for every organization and never changes. |
| `display_name` | string | The control’s display name, as English display text whose wording can change. |
| `section` | string | The section that the control belongs to, one of the 10 listed after this table; more values can be added, so treat an unknown one as a section of its own. |
| `setting_name` | string or null | The `name` of the entry in the organization’s effective settings that this control reads; `null` when it reads no such entry. |
| `status` | string | The reason for the control’s result; see [Status values](https://platform.claude.com/docs/en/manage-claude/compliance-security-posture/results-reference#status-values). |
| `rating` | string | The control’s result, which follows from `status`; see [Status values](https://platform.claude.com/docs/en/manage-claude/compliance-security-posture/results-reference#status-values). |
| `current_value` | string or null | The current value, as English display text whose wording can change; `null` on a manual control or when no value was read. |
| `desired_state` | string or null | The recommended value, as English display text whose wording can change; `null` when there is none for this organization. |
| `attestation` | object or null | The attestation that the response shows, also while it is not in effect; `null` while `status` is `descriptive`, `not_applicable`, or `not_evaluated`, and in the cases under [How an attestation shows in the response](https://platform.claude.com/docs/en/manage-claude/compliance-security-posture/results-reference#how-an-attestation-shows-in-the-response). |

`section` is one of `identity_access`, `data_privacy`, `capabilities`, `connectors_integrations`, `chats_desktop_mdm`, `cowork_admin_console`, `cowork_desktop_mdm`, `claude_code_admin_console`, `claude_code_managed_settings`, and `healthy_adoption`.

To compare values in code, look up `setting_name` in the [effective settings](https://platform.claude.com/docs/en/manage-claude/compliance-org-data#get-effective-organization-settings) of the same organization. The lookup can find nothing, and two controls can share one `setting_name`.

### `attestation` fields

| Field | Type | Description |
| ----- | ----- | ----- |
| `state` | string or null | Whether the attestation is in effect (`null` means it is); see [Attestation states](https://platform.claude.com/docs/en/manage-claude/compliance-security-posture/results-reference#attestation-states). |
| `attested_at` | string (RFC 3339, UTC) | When the attestation was made. |
| `comment` | string or null | The comment saved with the attestation, of at most 2,000 characters; `null` if there is none or if `comments_status` is not `available`. |
| `attested_by` | object or null | The person who attested; `null` when the key holds neither `read:compliance_user_data` nor `read:org_audit`, when that person’s account has been deleted or is being deleted, or when the endpoint does not return who attested for the organization. |

### `attested_by` fields

| Field | Type | Description |
| ----- | ----- | ----- |
| `type` | string | Always `user_actor`. |
| `user_id` | string | The user’s ID, which starts with `user_`. |

## Status values

`status` gives the reason for a control’s result, and each status has one `rating`.

| `status` | Kind of control | Meaning | `rating` | On the page |
| ----- | ----- | ----- | ----- | ----- |
| `passed` | automatic | The current value meets the recommended value. | `passed` | Passed |
| `matches_profile` | automatic | The current value equals the recommended value. | `passed` | Passed |
| `exceeds_baseline` | automatic | The current value is stricter than the recommended value. | `passed` | Passed |
| `failed_check_accepted_risk` | automatic | The automatic check fails, and an accepted risk is in effect. | `passed` | Passed |
| `failed` | automatic or manual | The current value does not meet the recommended value, or an attestation that the response leaves out gives this result. | `failed` | Failed, or Passed with a Completed attestation in effect |
| `review` | automatic | The current value is looser than the recommended value. | `failed` | Failed |
| `attested_completed` | manual | An attestation with the value Completed (`completed`) is in effect. | `passed` | Passed |
| `attested_accepted_risk` | manual | An attestation with the value Accepted risk (`accepted_risk`) is in effect. | `passed` | Passed |
| `not_attested` | manual | No attestation is in effect. | `not_attested` | Not attested |
| `attestation_not_enabled` | manual | Nobody can attest to the control. | `not_attested` | Descriptive |
| `descriptive` | information-only | The control is reported, not rated. | `descriptive` | Descriptive |
| `not_applicable` | any | The control does not apply to the organization. | `descriptive` | Descriptive |
| `not_evaluated` | any | The setting, or another setting that decides whether the control applies, could not be read. | `descriptive` | Descriptive |

No field names the kind of control; for `failed`, a `null` `current_value` marks a manual control. More values can be added, so count a control with an unknown `status` by its `rating` and read an unknown `rating` as not Passed. The status `review` and the attestation state `review_due` are not related.

## Attestation states

`state` says whether the attestation that the response shows is in effect.

| `state` | Meaning |
| ----- | ----- |
| `in_force` | The attestation is in effect. |
| `null` | The attestation is in effect, the same as `in_force`. This state appears only on a manual control. |
| `review_due` | The end date has come. |
| `setting_changed` | The check fails on a value other than the one whose risk was accepted, or the accepted risk was already recorded as ended. |
| `check_passing` | The check passes, so there is no risk to accept. |

When more than one reason applies, the response gives the first of `check_passing`, `setting_changed`, and `review_due`. From 00:00 UTC on its end date, an attestation is not in effect. The response has no end date, so `state` decides; an end date that was saved is the attestation activity’s [`review_date`](https://platform.claude.com/docs/en/manage-claude/compliance-security-posture/events-reference#attestation-activity). Read an unknown `state` as not in effect.

## How an attestation shows in the response

The response shows some attestations and leaves others out, so a `null` `attestation` does not prove that nobody attested.

| Kind of control | Attested as | `status` | `rating` | `attestation` |
| ----- | ----- | ----- | ----- | ----- |
| Manual | No attestation | `not_attested`, or `attestation_not_enabled` where nobody can attest | `not_attested` | `null` |
| Manual | Completed | `attested_completed` | `passed` | Shown |
| Manual | Accepted risk | `attested_accepted_risk` | `passed` | Shown |
| Manual | Failed (`control_failed`) | `failed` | `failed` | `null`: never shown |
| Automatic, check failed | No attestation | `failed` or `review` | `failed` | `null` |
| Automatic, check failed | Accepted risk | `failed_check_accepted_risk` | `passed` | Shown |
| Automatic, check failed | Completed | `failed`, even where the automatic check gives `review` | `failed` | `null`: never shown |
| Automatic, check failed | Failed | The `status` the automatic check gives | `failed` | `null`: never shown |
| Automatic, check passed | No attestation | `passed`, `matches_profile`, or `exceeds_baseline` | `passed` | `null` |
| Automatic, check passed | Completed | The `status` the automatic check gives | `passed` | `null`: never shown |
| Automatic, check passed | Accepted risk | The `status` the automatic check gives | `passed` | `null` while the check passes on the accepted value |
| Automatic, check passed | Failed | `failed` | `failed` | `null`: never shown |
| Information-only | Any value | `descriptive` | `descriptive` | `null`: never shown |
| Any, while the attestation is not in effect | A value that an earlier row shows | As with no attestation | As with no attestation | Shown, with a `state` other than `in_force` or `null` |
| Any, while the attestation is not in effect | A value that an earlier row leaves out | As with no attestation | As with no attestation | `null` |

Each row but the last two holds while the attestation is in effect. On an automatic control, an attestation is not in effect while the value that the check reads differs from the one that it was saved on. Every attestation that the response shows on an automatic control is an accepted risk. The [Activity Feed](https://platform.claude.com/docs/en/manage-claude/compliance-activity-feed) also records attestations of the kinds that the response leaves out.

## Count results

The response holds no score and no counts, overall or by group. On the Security posture page, the summary line says how many controls passed and how many controls the page counts. To count as the summary line does, count these entries:

| Number | Entries that it counts |
| ----- | ----- |
| Controls that passed | Entries rated `passed` |
| Total | Entries rated `passed`, `failed`, or `not_attested`, except those whose `status` is `attestation_not_enabled` |

The page shows the `attestation_not_enabled` entries as Descriptive and does not count them. Entries rated `descriptive` are in neither number.

Your result can differ from the page’s figure for reasons such as these:

* The response leaves out some controls that the page counts. So, both of your numbers can be lower than the page’s.
* An automatic control can have a failing check and a Completed attestation in effect. The page shows it as Passed, but the response rates it `failed`. So, your `failed` count can be higher than the page’s, and your `passed` count lower.
* Each request evaluates every control again, and so does each load of the page. A setting can change between your request and the page load. Or a setting can fail to be read for one and not the other.

Controls that the response leaves out are not named in it. Do not count such a control as Passed. Comparing `id` values with the organization’s earlier responses finds a control that an earlier response listed and this response omits. It cannot find a control that no response has listed.

Check four things when you count controls by `rating`.

| If you count | Also check |
| ----- | ----- |
| Passed (`passed`) | It includes every control with an accepted risk in effect, so look for `failed_check_accepted_risk` and `attested_accepted_risk`. |
| Failed (`failed`) | It includes a control attested as Failed (`control_failed`) and a failing automatic check with a Completed attestation in effect, which the Security posture page shows as Passed. |
| Not attested (`not_attested`) | It includes the entries whose `status` is `attestation_not_enabled`, which the Security posture page shows as Descriptive. |
| Descriptive (`descriptive`) | It can hide a control that could not be read, so look for `not_evaluated`. |

The Security posture page groups controls by product. You cannot rebuild those groups from the response. The only grouping field is `section`, and the page does not make its groups from sections alone. Counting by `section` works, but it gives different rows from the page’s.

## Who attested, and comments

`attested_by` is filled only for a key that holds `read:compliance_user_data` together with `read:compliance_org_data` or that holds `read:org_audit`. A key with only `read:compliance_user_data` gets a 403. The `user_id` in `attested_by` is the same as the `actor`’s `user_id` on the attestation activity. `attested_by` holds only the user ID: [List organization users](https://platform.claude.com/docs/en/manage-claude/compliance-org-data#list-organization-users) gives the name and email address of each current member. Before you add these scopes, see [Who can see who attested](https://platform.claude.com/docs/en/manage-claude/compliance-security-posture/overview#who-can-see-who-attested).

The endpoint returns no comments, even when the Security posture page shows one: every `comment` is `null`, and `comments_status` is `not_enabled` or `not_permitted`. So `not_enabled` and a `null` comment do not mean the attestation has no comment. `comments_status` says how to read a `null` comment, and the schema defines these values.

| `comments_status` | Meaning |
| ----- | ----- |
| `not_permitted` | The API key holds neither `read:compliance_user_data` nor `read:org_audit`, so every `comment` and every `attested_by` is `null`. |
| `requires_organization_key` | The API key was not created in the organization, as with a key for the parent organization, so every `comment` is `null`. Retrying does not help. |
| `available` | Comments were read, so a `null` comment means that there is none or that it was saved moments ago. |
| `not_enabled` | This endpoint does not return comments for the organization, so every `comment` is `null`. |
| `unavailable` | Comments could not be read for this response; a later request might succeed, but some causes last until the customer acts. |

More values can be added; read an unknown one as `unavailable`.

## Errors

Errors use the same body as the rest of the Compliance API. [Handle Compliance API errors](https://platform.claude.com/docs/en/manage-claude/compliance-errors) describes that body. This table lists the errors that this endpoint returns in its own way.

| Status and `error.type` | When | What to do |
| ----- | ----- | ----- |
| 400 `invalid_request_error` | `anthropic-version` is missing or invalid, the Compliance API is not enabled for the parent organization, or there is a query parameter. | Fix what `error.message` names. |
| 401 `authentication_error` | The key is missing, not recognized, or not a Compliance Access Key or Admin API key. | Send a valid Compliance Access Key in `x-api-key`. |
| 403 `permission_error` | The key may not call this endpoint, usually because it lacks both `read:compliance_org_data` and `read:org_audit`. | Use a key with either scope. |
| 404 `not_found_error` | See the causes listed after this table. | Do not retry at once. A 404 does not mean that the organization has no failed controls. |
| 429 `rate_limit_error` | The shared Compliance API rate limit, or this endpoint’s lower limit, is used up; `error.message` says which. | Wait for `retry-after`; see [429 Too Many Requests](https://platform.claude.com/docs/en/manage-claude/compliance-errors#429-too-many-requests). |
| 503 `overloaded_error`, with `error.details.error_code` of `posture_evaluation_failed` | The result could not be produced. | Wait for `retry-after`, then retry; if it recurs for one organization on later runs, contact Anthropic support once. |
| 503 with no `error_code`, or 504 `timeout_error` | A temporary failure. | Retry with exponential backoff. |

Causes of a 404:

* `organization_id` is not a UUID, names no organization, or names a deleted one.
* `organization_id` names the parent organization, an organization under another parent, or one that a single-organization key does not cover.
* The organization is not on Claude Enterprise, or Security posture is not available to it, as with a Claude Console organization.
* The Security posture page has been turned off for the organization (see [Security posture availability](https://platform.claude.com/docs/en/manage-claude/compliance-security-posture/overview#availability)).
* Security posture is available to the organization, but the endpoint does not serve it.
* Availability could not be checked; a later request can succeed.

Every 404 has the same body, as does a path that does not exist.

## Freshness and side effects

The endpoint evaluates every control when you call it, and `evaluated_at` is that time.

* A change from the last few minutes might not show.
* A result can change with no setting changed, for example when an end date comes or Anthropic changes a recommended value.
* If Anthropic rewords a current value, an accepted risk on it is not in effect.
* A call stores no result and ends no attestation.
* A request with either a key for the parent organization or a key for a single organization on Claude Enterprise records one `compliance_api_accessed` activity. It does so when the request passes the key, scope, and version checks without a query parameter, whether it succeeds or fails. The activity’s `url` names the organization read, and `organization_uuid` is `null` for a key for the parent organization.